Loading

Discernment for user experience

Lesson 715 min
In this lessonBy the end, you’ll be able to
  • Apply hierarchy, user flows, accessibility, and feedback patterns when specifying what AI should build
  • Critique AI-generated designs using feedback specific enough to act on
  • Make intentional tradeoff decisions between speed, polish, and user needs

Discernment for user experience

Loading

Discernment for user experience · 2 min

SummaryTranscript

As AI speeds up implementation, design becomes the differentiator. This lesson covers the UX principles that matter most when working with AI, why “make it look good” produces nothing useful, and how to close the gap between a critique you’d give a colleague and a description AI can execute.

Loading

Key takeaways

  • When implementation is fast, experience is the differentiator. Design literacy is a core builder skill.
  • “Make it look good” is a wish, not a spec. Describe experience with the same precision as a function.
  • AI does not get accessibility right by default. Specify it, then audit what you get back.
  • A good critique and an actionable AI description are different artifacts. Learn to translate between them.

Exercise

The Clinic Wait Time Project, Part 3

Write a design spec for your clinic app — user flows, information hierarchy, interaction patterns — then rebuild it with AI against that spec. Critique the result: where did AI nail it, and where is it technically correct but experientially flat? Run a quick accessibility audit and document what AI missed.

  • Clarity & Mental Model — Does the output use language and patterns a clinic admin would recognize?
  • Information Hierarchy — Is the most important information the first thing users see?
  • Accessibility — Does it pass color contrast, screen reader, and keyboard navigation checks?
  • Feedback & Error Handling — Does the interface acknowledge user actions and explain what to do when something goes wrong?

Lesson reflection

  • How much of your design spec describes what the interface does versus how it should feel to use?
  • After running the accessibility check, did you build with accessibility in mind from the start, or add it at the end?

What's next

You’ve looked at your Clinic Wait Time Checker through both a code lens and a UX lens. In the next lesson, you’ll tackle the hardest question: what does it mean to actually stand behind what you build?